# Claude Quickstarts

Claude Quickstarts is a collection of projects designed to help developers quickly get started with building  applications using the Claude API. Each quickstart provides a foundation that you can easily build upon and customize for your specific needs.

## Getting Started

To use these quickstarts, you'll need an Claude API key. If you don't have one yet, you can sign up for free at [console.anthropic.com](https://console.anthropic.com).

## Available Quickstarts

### Customer Support Agent

A customer support agent powered by Claude. This project demonstrates how to leverage Claude's natural language understanding and generation capabilities to create an AI-assisted customer support system with access to a knowledge base.

[Go to Customer Support Agent Quickstart](./customer-support-agent)

### Financial Data Analyst

A financial data analyst powered by Claude. This project demonstrates how to leverage Claude's capabilities with interactive data visualization to analyze financial data via chat.

[Go to Financial Data Analyst Quickstart](./financial-data-analyst)

### Computer Use Demo

An environment and tools that Claude can use to control a desktop computer. This project demonstrates how to leverage the computer use capabilities of Claude, including support for the latest `computer_toolset_20260801` toolset shape, where each computer action is a member tool the model calls by name.

[Go to Computer Use Demo Quickstart](./computer-use-demo)

### Computer Use Best Practices

A pedagogical, native-macOS reference implementation of a computer-use agent. Unlike the containerized Computer Use Demo, this project runs directly against the macOS desktop (run it in a VM!) and demonstrates common patterns for building more reliable and cost-effective computer-use agents: explicit tool definitions, correct image sizing and pruning, prompt caching, server-side compaction, batched tool calls, a sandboxed shell, and trajectory recording. It pairs with Anthropic's [computer-use best-practices guide](https://claude.com/blog/best-practices-for-computer-and-browser-use-with-claude).

[Go to Computer Use Best Practices Quickstart](./computer-use-best-practices)

### Browser Use Demo

A complete reference implementation for browser automation powered by Claude. This project demonstrates how to give Claude the ability to navigate websites, inspect and interact with DOM elements, extract content, and fill forms using a custom Playwright-backed browser tool.

[Go to Browser Use Demo Quickstart](./browser-use-demo)

### Browser Toolset Quickstart

The minimal CDP example of Claude's browser toolset (`browser_toolset_20260801`), in Python and TypeScript. It has a small driver for one Chromium tab over the Chrome DevTools Protocol, a script that runs the driver with the tool runner, and a script that exercises it without a model. It shows the interface and is not production code.

[Go to Browser Toolset Quickstart](./browser-toolset)

### Computer Toolset Quickstart

The minimal VNC example of Claude's computer toolset (`computer_toolset_20260801`), in Python and TypeScript. It has a small driver for one desktop over VNC (the RFB protocol, no VNC library), a script that runs the driver with the tool runner, and a script that exercises it without a model. It shows the interface and is not production code.

[Go to Computer Toolset Quickstart](./computer-toolset)

### Autonomous Coding Agent

An autonomous coding agent powered by the Claude Agent SDK. This project demonstrates a two-agent pattern (initializer + coding agent) that can build complete applications over multiple sessions, with progress persisted via git and a feature list that the agent works through incrementally.

[Go to Autonomous Coding Agent Quickstart](./autonomous-coding)

### Pull Request Review Crew

A crew of agents on the Claude Agent SDK that reviews each pull request. This project demonstrates how to split code review into steps with their own agents and prompts (find, prove, fix and review), while plain code decides what stands: every finding needs a failing test that the crew's code runs, and every fix must pass it. The crew rates each change's risk, leaves one comment with its fixes, and runs in GitHub Actions or from the command line.

[Go to Pull Request Review Crew Quickstart](./pr-review-crew)

### Managed Agents: Chat SDK

A browser chat app powered by Claude Managed Agents and Vercel's Chat SDK. This project demonstrates how to pair a persistent Managed Agents session per conversation with a chat surface: a research analyst researches with web search and streams its brief token by token while a live feed shows the tool calls. The same handler runs on Slack, Teams, Discord, Telegram, or WhatsApp by swapping the Chat SDK adapter.

[Go to Managed Agents Chat SDK Quickstart](./managed-agents/chat-sdk)

### Managed Agents with CopilotKit and AG-UI

A personal finance assistant chat app built on a Claude Managed Agent and rendered with CopilotKit. This project demonstrates how to bridge a managed-agent session to the AG-UI protocol, stream replies token by token with event deltas, and render agent tool calls as interactive generative UI components in the chat.

[Go to Managed Agents with CopilotKit Quickstart](./managed-agents/copilot-kit-ag-ui)

### Managed Agents: Daily Brief

A scheduled agent that reads your Slack channels and GitHub pull requests each weekday and posts one short brief to Slack, built on Claude Managed Agents. This project demonstrates a deployment defined entirely as files applied with `ant apply` (agent, environment, two memory stores, vault, cron deployment), a read-only preferences store next to a read-write state store, and run steps designed to fail well unattended: per-source bookmarks, a ledger against repeats, and a source that could not be read reported as unreadable rather than as a quiet day.

[Go to Managed Agents Daily Brief Quickstart](./managed-agents/daily-brief)

### Managed Agents: Knowledge Wiki

A deal-room knowledge wiki built with Claude Managed Agents. This project demonstrates how to distill a document corpus once into a versioned memory-store knowledge wiki — using one dynamic workflow run that extracts, resolves, and consolidates — then answer repeated analyst questions from the wiki with provenance on every fact and a lower per-question cost than raw-document search. The worked example is a real M&A data room fetched from public SEC EDGAR filings.

[Go to Managed Agents Knowledge Wiki Quickstart](./managed-agents/knowledge-wiki)

### Managed Agents: Linear

An agent you can @mention or assign in Linear, backed by a Claude Managed Agent. This project demonstrates a stateless webhook bridge on Linear's Agent Platform: an `AgentSessionEvent` creates a Managed Agents session with the Linear session and organization IDs stored in session metadata, and the `session.status_idled` webhook reads that metadata back to post the reply as a comment. It installs through Linear OAuth with `actor=app`.

[Go to Managed Agents Linear Quickstart](./managed-agents/linear)

### Managed Agents: MCP Server (TypeScript)

An MCP server that exposes the Claude Managed Agents Sessions API as nine tools. This project demonstrates how to let Claude Desktop, Claude Code, or claude.ai drive the agents already in your workspace: list them, start a session, send a message, and wait for the reply, over stdio or Streamable HTTP. One tool, `wait_for_idle`, turns the session's event stream into a single request/response call, and an agent allowlist limits what a bearer-token holder can reach.

[Go to Managed Agents MCP Server (TypeScript) Quickstart](./managed-agents/mcp-server-typescript)

### Managed Agents: Road Trip Planner

A national-park road trip planner built directly on a Claude Managed Agents session, in Next.js with no chat framework and no database. This project demonstrates four API features on one screen: token-by-token streaming with `event_deltas` on the session event stream, vault credentials injected at a specific request location (`injection_location`), a per-session model override with `agent_with_overrides`, and a `multiagent` coordinator that hands its draft to a reviewer agent in a session thread.

[Go to Managed Agents Road Trip Planner Quickstart](./managed-agents/roadtrip-planner)

### Managed Agents: Sentry

A scheduled Sentry triage agent built on Claude Managed Agents. This project demonstrates a deployment that starts a session on a cron schedule with no host process, Sentry's Agent Plugin for guided setup, and a refreshable MCP OAuth credential persisted in a vault for issue triage and Seer root-cause analysis.

[Go to Managed Agents Sentry Quickstart](./managed-agents/sentry)

### Managed Agents: Sentry Autofix

A production error fixed by pull request, with Claude Managed Agents and the Sentry MCP server. This project demonstrates a webhook-driven session per Sentry issue: the agent reads the stack trace and Seer's root cause analysis, reproduces the bug with a failing test in a mounted GitHub repository, and pushes a branch, and the host opens the pull request through a custom tool so a person reviews every fix. Setup runs in Claude Code with Sentry's Agent Plugin. Credentials stay in a vault outside the sandbox, the sandbox has no route to the open internet, and each session has a hard spend cap.

[Go to Managed Agents Sentry Autofix Quickstart](./managed-agents/sentry-autofix)

### Managed Agents: Slack

A Slack bot backed by a Claude Managed Agent. This project demonstrates a stateless webhook bridge: an `@mention` creates a Managed Agents session with the channel and thread stored in session metadata, and the `session.status_idled` webhook reads that metadata back to post the reply in-thread. There is no database and no long-lived connection.

[Go to Managed Agents Slack Quickstart](./managed-agents/slack)

## General Usage

Each quickstart project comes with its own README and setup instructions. Generally, you'll follow these steps:

1. Clone this repository
2. Navigate to the specific quickstart directory
3. Install the required dependencies
4. Set up your Claude API key as an environment variable
5. Run the quickstart application

## Explore Further

To deepen your understanding of working with Claude and the Claude API, check out these resources:

- [Claude API Documentation](https://docs.claude.com)
- [Claude Cookbooks](https://github.com/anthropics/claude-cookbooks) - A collection of code snippets and guides for common tasks
- [Claude API Fundamentals Course](https://github.com/anthropics/courses/tree/master/anthropic_api_fundamentals)

## Contributing

We welcome contributions to the Claude Quickstarts repository! If you have ideas for new quickstart projects or improvements to existing ones, please open an issue or submit a pull request.

## Community and Support

- Join our [Anthropic Discord community](https://www.anthropic.com/discord) for discussions and support
- Check out the [Anthropic support documentation](https://support.anthropic.com) for additional help

## License

This project is licensed under the MIT License - see the [LICENSE](LICENSE) file for details.
